---
title: Fallback credit pricing
url: https://platform.claude.com/docs/en/build-with-claude/fallback-credit/pricing
description: What the credit takes off a retry's bill, and where the response shows it.
featureMetadata:
  status: beta
  betaHeader: fallback-credit-2026-07-01
  supportedModels:
    - claude-fable-5-2
    - claude-mythos-5-2
    - claude-fable-5-1
    - claude-mythos-5-1
    - claude-fable-5
    - claude-opus-5-6
    - claude-opus-5-5
    - claude-opus-5
    - claude-sonnet-5-6
    - claude-sonnet-5-5
  supportedPlatforms:
    Claude API: beta
    Amazon Bedrock:
      availability: beta
      note: On Claude Models on Google Cloud (Google managed) and Amazon Bedrock, the token is bound to your caller identity (there are no workspaces).
    Amazon Bedrock (bedrock-runtime):
      availability: beta
      note: On Claude Models on Google Cloud (Google managed) and Amazon Bedrock, the token is bound to your caller identity (there are no workspaces).
    Claude Platform on AWS: beta
    Claude Models on Google Cloud (Anthropic managed): beta
    Claude Models on Google Cloud (Google managed):
      availability: beta
      note: On Claude Models on Google Cloud (Google managed) and Amazon Bedrock, the token is bound to your caller identity (there are no workspaces).
    Microsoft Foundry: beta
---

## Rates

Fallback credit has no charge. On the retry, the tokens that the refused request read from its cache are billed at the fallback model’s cache read price, not its write price. Everything else is billed at the usual [model prices](https://platform.claude.com/docs/en/about-claude/pricing#model-pricing).

## How usage is counted

The credit moves tokens between two fields of the retry’s `usage`. `cache_creation_input_tokens` is lower, and `cache_read_input_tokens` is higher by the same amount. Only the bill changes: the cache is still written, so the next turn on that model can read it.

* The amount is measured on the prompt as the fallback model counts it and never exceeds what the refused request read from its cache.
* The amount can be zero on a redeemed token, such as when the fallback model’s cache already holds the prompt.
* The credit values the cache at the 5-minute write price.
* A partial response that you send back is billed as normal input.
* The credit doesn’t refund the refusal or server tools that ran before it. [Refusals and fallback pricing](https://platform.claude.com/docs/en/build-with-claude/refusals-and-fallback/pricing) says which refusals are billed.
* A rejected retry isn’t billed. A retry that was served at the normal price is never credited later.

## Worked example

Suppose a request reads 100,000 tokens from Claude Opus 5.5’s cache and is refused. You retry on Claude Opus 4.8, where the prompt has the same count. Prices are in USD.

| Retry | Cached tokens billed as | Cost of those tokens |
| ----- | ----- | ----- |
| No token | 5-minute cache writes, at $6.25 per million | $0.625 |
| With the token | Cache reads, at $0.50 per million | $0.05 |

## Controlling spend

* **Send the beta on every request that might be refused:** A refusal has a token only when its request had the beta.
* **Retry within 5 minutes:** After that, the token expires and the retry pays the write price.
* **Continue when you can:** The fallback model writes only the rest of the answer, and finished server tools aren’t billed again.
* **Watch best-effort retries:** They succeed at the normal price when the token fails. Log `usage.fallback_credit.status.reason` to find the cause.

## More on fallback credit

<CardGroup cols={2}>
  <Card title="Fallback credit" icon="scales" href="https://platform.claude.com/docs/en/build-with-claude/fallback-credit">
    Retry a refused request on another model without paying to cache the conversation twice.
  </Card>

  <Card title="Fallback credit troubleshooting" icon="tool" href="https://platform.claude.com/docs/en/build-with-claude/fallback-credit/troubleshooting">
    Fixes for a missing token, a credit that didn’t apply, and each error that a retry can return.
  </Card>
</CardGroup>

## Reference

<CardGroup cols={2}>
  <Card title="Fallback credit redemption" icon="file" href="https://platform.claude.com/docs/en/build-with-claude/fallback-credit/redemption">
    When a refusal has a credit token, what a retry must match, and how each mode and platform handles it.
  </Card>
</CardGroup>

## Examples

<CardGroup cols={2}>
  <Card title="Recovering from a rejected fallback credit retry" icon="scales" href="https://platform.claude.com/docs/en/build-with-claude/refusals-and-fallback/examples/recovering-from-a-rejected-fallback-credit-retry">
    Step down through simpler retries when the API rejects a credit token, without running server tools twice.
  </Card>
</CardGroup>