---
title: Fallback credit troubleshooting
url: https://platform.claude.com/docs/en/build-with-claude/fallback-credit/troubleshooting
description: Fixes for a missing token, a credit that didn't apply, and each error that a retry can return.
featureMetadata:
  status: beta
  betaHeader: fallback-credit-2026-07-01
  supportedModels:
    - claude-fable-5-2
    - claude-mythos-5-2
    - claude-fable-5-1
    - claude-mythos-5-1
    - claude-fable-5
    - claude-opus-5-6
    - claude-opus-5-5
    - claude-opus-5
    - claude-sonnet-5-6
    - claude-sonnet-5-5
  supportedPlatforms:
    Claude API: beta
    Amazon Bedrock:
      availability: beta
      note: On Claude Models on Google Cloud (Google managed) and Amazon Bedrock, the token is bound to your caller identity (there are no workspaces).
    Amazon Bedrock (bedrock-runtime):
      availability: beta
      note: On Claude Models on Google Cloud (Google managed) and Amazon Bedrock, the token is bound to your caller identity (there are no workspaces).
    Claude Platform on AWS: beta
    Claude Models on Google Cloud (Anthropic managed): beta
    Claude Models on Google Cloud (Google managed):
      availability: beta
      note: On Claude Models on Google Cloud (Google managed) and Amazon Bedrock, the token is bound to your caller identity (there are no workspaces).
    Microsoft Foundry: beta
---

## The refusal has no token

Retry without one. If the field is missing, send the `fallback-credit-2026-07-01` beta on the first request. If it’s `null`, the most common cause is that the request read nothing from the cache. [When a refusal has a token](https://platform.claude.com/docs/en/build-with-claude/fallback-credit/redemption#when-a-refusal-has-a-token) lists the conditions.

## The retry succeeded, and the cache was still billed as a write

Read `usage.fallback_credit.status`. With `not_applied`, `reason` names the check that failed, and a corrected retry can often still redeem within 5 minutes. With `redeemed`, only the part that the first model read from its cache is credited.

## The bodies match, and the API says that they don’t

Send the same betas on both requests. A beta on only one of them can fail the match with the same message as a body difference. Also, check that your code didn’t remove thinking blocks.

## Both forms of the retry are rejected

Discard the token. It can’t be redeemed when server tools ran and the request also set an output format or forced a tool. A retry without it runs and bills those tools again, so show the cost or the error to your caller.

## Errors

Every token error starts with `fallback_credit_token:`. A 400 error without that prefix is the fallback model’s own validation.

Unless an entry says otherwise, these are 400 `invalid_request_error` responses.

### Request doesn’t match

```text wrap
fallback_credit_token: request body (including render-shaping fields such as tool_choice/thinking) does not match the original refused request
```

* You added the partial response, and it doesn’t match or isn’t accepted. Resend the request without the assistant message, still with the token.
* A field, a message, or a beta differs from the refused request. Restore it or retry without the token.

### Token expired

```text wrap
fallback_credit_token: has expired; retry without it
```

More than 5 minutes have passed. Retry without the token.

### Model isn’t permitted

```text wrap
fallback_credit_token: is not valid for model `{model}`
```

The retry’s model isn’t a permitted fallback model for this refusal. Use one of the [permitted fallback models](https://platform.claude.com/docs/en/build-with-claude/refusals-and-fallback/reference/fallback-models#permitted-fallback-models) or drop the token.

### Response must be continued

```text wrap
fallback_credit_token: this token must be redeemed by continuing the partial response (append the assistant content from the refusal)
```

Server tools ran before the refusal. [Continue a partial response](https://platform.claude.com/docs/en/build-with-claude/fallback-credit#continue-a-partial-response).

### Output format rules out continuing

```text wrap
fallback_credit_token: the appended-assistant retry form is not available for requests with output_format set; resend the original request body (without the appended assistant message) to redeem this token.
```

The request set `output_config.format`. Resend it without the assistant message.

### Forced tool choice rules out continuing

```text wrap
fallback_credit_token: the appended-assistant retry form is not available for requests with a forced tool_choice; resend the original request body (without the appended assistant message) to redeem this token.
```

The request’s `tool_choice` is `any` or `tool`. Resend it without the assistant message.

### Fields must be left out

```text wrap
fallback_credit_token: {fields} must be omitted from the retry to redeem the token
```

The fallback model doesn’t accept settings that the refused request used. Remove the listed fields and resend with the same token.

### Combined with `fallbacks`

```text wrap
fallback_credit_token: cannot be combined with `fallbacks`
```

The retry sets `fallbacks`. Remove `fallbacks`.

### Token is malformed

```text wrap
fallback_credit_token: invalid or malformed
```

The token was changed or cut off. Send it exactly as received or retry without it.

### Wrong workspace

```text wrap
fallback_credit_token: does not belong to this workspace
```

The retry came from another workspace. Send it from the workspace that got the refusal.

### Wrong organization

```text wrap
fallback_credit_token: does not belong to this organization
```

The retry came from another organization. On Claude Models on Google Cloud (Google managed) and Amazon Bedrock, the message ends with `this account`. Send it with the same credentials as the refused request.

### Wrong platform

```text wrap
fallback_credit_token: was issued on a different platform
```

The token came from another platform. Retry on that platform or drop the token.

### Already redeemed

```text wrap
fallback_credit_token: has already been redeemed; retry without it
```

A token from a message thread works once. Retry without the token.

### Restricted sandbox

```text wrap
fallback_credit_token: cannot be redeemed from a sandbox with restricted network access; retry without it
```

Code in a sandbox with limited networking sent the retry. Retry without the token.

### Object form needs the beta

```text wrap
fallback_credit_token: Input should be a valid string
```

The token is an object, and the request lacks `fallback-credit-2026-07-01`. Send that beta or send the token as a string.

### Redemption is unavailable

This is a 529 `overloaded_error` response.

```text wrap
fallback_credit_token: redemption temporarily unavailable
```

The token can’t be checked at the moment. Send the same request with the same token within the 5 minutes. The SDK retries this status for you.

## Debugging tips

* **Compare the requests:** Log both bodies and both `anthropic-beta` headers. Key order and whitespace don’t matter.
* **Get the reason:** Send the token with `mode: "best_effort"` in a test and read `reason` in the response. That request is billed.
* **Ask for help:** Send support the [request IDs](https://platform.claude.com/docs/en/api/errors#request-id) of the refusal and the retry.

## More on fallback credit

<CardGroup cols={2}>
  <Card title="Fallback credit" icon="scales" href="https://platform.claude.com/docs/en/build-with-claude/fallback-credit">
    Retry a refused request on another model without paying to cache the conversation twice.
  </Card>

  <Card title="Fallback credit pricing" icon="coins" href="https://platform.claude.com/docs/en/build-with-claude/fallback-credit/pricing">
    What the credit takes off a retry’s bill, and where the response shows it.
  </Card>
</CardGroup>

## Reference

<CardGroup cols={2}>
  <Card title="Fallback credit redemption" icon="file" href="https://platform.claude.com/docs/en/build-with-claude/fallback-credit/redemption">
    When a refusal has a credit token, what a retry must match, and how each mode and platform handles it.
  </Card>
</CardGroup>

## Examples

<CardGroup cols={2}>
  <Card title="Recovering from a rejected fallback credit retry" icon="scales" href="https://platform.claude.com/docs/en/build-with-claude/refusals-and-fallback/examples/recovering-from-a-rejected-fallback-credit-retry">
    Step down through simpler retries when the API rejects a credit token, without running server tools twice.
  </Card>
</CardGroup>
