---
title: Fallback credit redemption
url: https://platform.claude.com/docs/en/build-with-claude/fallback-credit/redemption
description: When a refusal has a credit token, what a retry must match, and how each mode and platform handles it.
featureMetadata:
  status: beta
  betaHeader: fallback-credit-2026-07-01
  supportedModels:
    - claude-fable-5-2
    - claude-mythos-5-2
    - claude-fable-5-1
    - claude-mythos-5-1
    - claude-fable-5
    - claude-opus-5-6
    - claude-opus-5-5
    - claude-opus-5
    - claude-sonnet-5-6
    - claude-sonnet-5-5
  supportedPlatforms:
    Claude API: beta
    Amazon Bedrock:
      availability: beta
      note: On Claude Models on Google Cloud (Google managed) and Amazon Bedrock, the token is bound to your caller identity (there are no workspaces).
    Amazon Bedrock (bedrock-runtime):
      availability: beta
      note: On Claude Models on Google Cloud (Google managed) and Amazon Bedrock, the token is bound to your caller identity (there are no workspaces).
    Claude Platform on AWS: beta
    Claude Models on Google Cloud (Anthropic managed): beta
    Claude Models on Google Cloud (Google managed):
      availability: beta
      note: On Claude Models on Google Cloud (Google managed) and Amazon Bedrock, the token is bound to your caller identity (there are no workspaces).
    Microsoft Foundry: beta
---

## Betas

Send one of these on the request that might be refused and one on the retry. They don’t have to be the same. The outcome is the `usage.fallback_credit` object.

| Beta | Token fields on a refusal | Object form and outcome |
| ----- | ----- | ----- |
| `fallback-credit-2026-07-01` | Yes | Yes |
| `fallback-credit-2026-06-01` | Yes | No |
| `server-side-fallback-2026-07-01` | Yes | No |
| `server-side-fallback-2026-06-01` | Yes | No |

Claude Models on Google Cloud (Google managed) and Amazon Bedrock return a 400 error for `server-side-fallback-2026-07-01`.

## When a refusal has a token

`stop_details.fallback_credit_token` has a value only when all of these hold. Otherwise, it and `fallback_has_prefill_claim` are `null`.

* The model supports [fallback credit](https://platform.claude.com/docs/en/build-with-claude/fallback-credit#feature-availability).
* The request read tokens from the cache or produced output that another model can continue.
* The refusal meets any [extra conditions for its category](https://platform.claude.com/docs/en/build-with-claude/fallback-credit/redemption#categories-with-extra-conditions).
* The request isn’t part of a batch.
* The refusal doesn’t come after a tool call that didn’t match your schema, as [Structured outputs and strict tool use](https://platform.claude.com/docs/en/build-with-claude/refusals-and-fallback/server-side-fallback/responses#structured-outputs-and-strict-tool-use) describes.
* The request doesn’t turn on `resumption`. With it, [resume on another model](https://platform.claude.com/docs/en/build-with-claude/resumption-refusals#retry-on-another-model).

In a stream, both fields arrive in the final `message_delta`. A token from partial output alone lets the retry continue and credits nothing. A retry that’s refused too can return a new token.

### Categories with extra conditions

If the [refusal category](https://platform.claude.com/docs/en/build-with-claude/refusals-and-fallback/reference/categories#handling-by-category) is `general_harms` or `reasoning_extraction`, the refusal has a token only when both of these also hold:

* The request read tokens from the cache. Output alone isn’t enough.
* No server or MCP tools ran. This condition doesn’t apply on [two cloud platforms](https://platform.claude.com/docs/en/build-with-claude/fallback-credit/redemption#cloud-platforms).

A token for either category redeems only with the unchanged request, and `fallback_has_prefill_claim` is never `true`.

## The token field

(See `create.fallback_credit_token` on `beta/messages/create` in [the API reference](https://platform.claude.com/docs/en/api/beta/messages/create#create.fallback_credit_token).)

## Retry forms

(See `beta_refusal_stop_details.fallback_has_prefill_claim` on `beta/messages` in [the API reference](https://platform.claude.com/docs/en/api/beta/messages#beta_refusal_stop_details.fallback_has_prefill_claim).)

* With `true`, the unchanged request also redeems, unless server or MCP tools ran before the refusal.
* `output_format` stands for `output_config.format` too, and a forced `tool_choice` has the type `any` or `tool`.
* The field can be missing while the token has a value. [Cloud platforms](https://platform.claude.com/docs/en/build-with-claude/fallback-credit/redemption#cloud-platforms) says where, and which form to send.
* Thinking stays on for a continued response only when the partial output ended with a server or MCP tool result. Otherwise, the model resumes the text directly.

### Content to send back

When the token can continue the response, `content` holds only the model’s output, and the explanation is in `stop_details.explanation`. Make these changes, in order:

1. Leave out each client `tool_use` block that has no `tool_result`.
2. Leave out a `fallback` block from an earlier server-side fallback. To keep it in place, send a `server-side-fallback` beta, which the block needs.
3. If the last block is `text`, strip its trailing whitespace.

## Fields that must match

The API compares the parsed requests, so key order and whitespace don’t matter.

| Rule | Fields |
| ----- | ----- |
| Must match | `system`, `messages`, `tools`, `tool_choice`, `thinking`, `cache_control`, `output_config`, `mcp_servers`, `context_management`, and `container` |
| Can change | `model`, `max_tokens`, `stop_sequences`, `stream`, `metadata`, `service_tier` |
| Can be removed, not added | `speed: "fast"`. It can stay only where the fallback model has fast mode |
| Must be removed | `fallbacks` |

* Don’t remove `thinking`, `redacted_thinking`, or `connector_text` blocks from earlier turns. The API handles them.
* On the Claude API, Claude Platform on AWS, and Microsoft Foundry, the retry can change, add, or remove the top-level `output_config.effort`, unless the token came from a message thread or the retry also has to leave out `thinking` or `output_config.task_budget`.
* If the refused request left out `thinking`, the retry can send `{"type": "disabled"}`, unless it also leaves out a field under the next rule.
* A token from a request with `server-side-fallback-2026-07-01` also lets the retry leave out `thinking`, `output_config.effort`, or `output_config.task_budget` when the fallback model rejects that value. Remove the field. Don’t substitute a value.
* With any other token, a setting that the fallback model rejects leaves no valid retry, apart from effort and speed. Retry without the token.

### Betas that must match

Send the same betas on both requests. Don’t add or drop one because of the model. These are exempt:

* `server-side-fallback` and `fallback-credit` betas. The retry still needs one of them.
* `fast-mode-2026-02-01`, on the Claude API. On Claude Models on Google Cloud (Google managed), the retry must leave it out.
* `thinking-binding-controls-2026-08-01`, except on Claude Models on Google Cloud (Google managed) and Amazon Bedrock.

`context-1m-2025-08-07` has no effect on models whose context window is 1M tokens, so leave it off both requests.

## Redemption modes

|  | `strict` | `best_effort` |
| ----- | ----- | ----- |
| A token check fails | 400 error, and nothing is billed | The retry is served at the normal price |
| Redemption is unavailable | 529 error | The retry is served at the normal price |
| The token must continue the response, and the retry doesn’t | 400 error | Served, so server tools run and are billed again |
| A continued response whose token fails | 400 error | 400 error on models that reject prefill |

Besides the two failures that `mode` lists, a continued response for a request that can’t be continued returns a 400 error in both modes.

## Outcome

(See `beta_fallback_credit_usage` on `beta/messages` in [the API reference](https://platform.claude.com/docs/en/api/beta/messages#beta_fallback_credit_usage).)

In a stream, the object arrives in `message_start` and again in the final `message_delta`. It describes that response only.

| `reason` | Meaning | To redeem within the 5 minutes |
| ----- | ----- | ----- |
| `body_mismatch` | A field, a message, or a beta differs from the refused request | Restore it or leave out the assistant message that you added |
| `variant_fields_present` | The fallback model doesn’t accept some settings | Remove the fields in `remove_to_redeem` |
| `continuation_only` | Server tools ran, and the retry didn’t continue the response | Add the refused `content` |
| `invalid_target_model` | The model isn’t a permitted fallback model for this refusal | Use a [permitted one](https://platform.claude.com/docs/en/build-with-claude/refusals-and-fallback/reference/fallback-models#permitted-fallback-models) |
| `wrong_organization`, `wrong_workspace`, `wrong_platform` | The token was issued somewhere else | Retry from where the refusal came |
| `temporarily_unavailable` | The token couldn’t be checked | Send the same request again |
| `expired` | The 5 minutes have passed, or a single-use token can’t be used | Not possible |
| `reprice_unavailable`, `not_enabled` | The request was served with no credit. These two appear in either mode | Nothing to change |
| `continuation_excluded` | Not returned, because that case is a 400 error in both modes | Nothing to handle |

## Scope and lifetime

| Limit | Value | At the limit |
| ----- | ----- | ----- |
| Lifetime | 5 minutes from the refusal | 400 error, or `expired` |
| Scope | The organization and workspace that got the refusal | 400 error, or `wrong_organization` or `wrong_workspace` |
| Uses | Any number within the lifetime. 1 for a token from a message thread | 400 error, or `expired` |

Outside message threads, a token is stateless: the API stores nothing about it. No endpoint reads or revokes a token. Token counting rejects the field.

## Message threads

With [message threads](https://platform.claude.com/docs/en/build-with-claude/message-threads), a refused request returns a single-use token. Retry with a request that creates a thread or uses none. Send the whole conversation with the `system` and `tools` in effect. A continue request can’t redeem a token. A failure such as a timeout can use up the token without saying so.

## Cloud platforms

| Platform | Difference |
| ----- | ----- |
| Amazon Bedrock | The token is bound to your caller identity and redeems only with the unchanged request |
| Claude Models on Google Cloud (Google managed) | The token is bound to your caller identity and redeems only with the unchanged request |
| Microsoft Foundry | The token is bound to the organization and workspace, as on the Claude API |

On these platforms, `fallback_has_prefill_claim` can be missing while the token has a value. The form to send then depends on the platform:

* **Claude Models on Google Cloud (Google managed) and Amazon Bedrock:** Send the unchanged request.
* **Microsoft Foundry:** For a [category with extra conditions](https://platform.claude.com/docs/en/build-with-claude/fallback-credit/redemption#categories-with-extra-conditions), send the unchanged request. Otherwise, try continuing the response first, then the unchanged request.

A token from Claude Models on Google Cloud (Google managed) or Amazon Bedrock redeems only on the platform that issued it. On those two platforms, a category with extra conditions can have a token even after server tools ran. In any category, the unchanged request can run and bill those tools again.

## More on fallback credit

<CardGroup cols={2}>
  <Card title="Fallback credit" icon="scales" href="https://platform.claude.com/docs/en/build-with-claude/fallback-credit">
    Retry a refused request on another model without paying to cache the conversation twice.
  </Card>

  <Card title="Fallback credit pricing" icon="coins" href="https://platform.claude.com/docs/en/build-with-claude/fallback-credit/pricing">
    What the credit takes off a retry’s bill, and where the response shows it.
  </Card>

  <Card title="Fallback credit troubleshooting" icon="tool" href="https://platform.claude.com/docs/en/build-with-claude/fallback-credit/troubleshooting">
    Fixes for a missing token, a credit that didn’t apply, and each error that a retry can return.
  </Card>
</CardGroup>

## Examples

<CardGroup cols={2}>
  <Card title="Recovering from a rejected fallback credit retry" icon="scales" href="https://platform.claude.com/docs/en/build-with-claude/refusals-and-fallback/examples/recovering-from-a-rejected-fallback-credit-retry">
    Step down through simpler retries when the API rejects a credit token, without running server tools twice.
  </Card>
</CardGroup>